# Client Best Practices
Source: https://modelcontextprotocol.io/docs/2026-07-28/develop/clients/client-best-practices

Patterns for scaling MCP host applications across many servers and tools.

As MCP host applications, such as agents, connect to more MCP servers and accumulate access to hundreds or thousands of tools, naive approaches to tool management break down. Loading every tool definition into the model's context window upfront wastes tokens, increases latency, and degrades model performance. Passing large intermediate results through the model between sequential tool calls compounds the problem.

Two patterns address these challenges: **progressive discovery**, which controls *when* tool definitions enter context, and **programmatic tool calling**, which controls *how* tools are invoked.

## Progressive Tool Discovery

Naive MCP host implementations pass the tool definitions of every connected server directly to the model at the start of each conversation. For a handful of tools, this is perfectly reasonable. But when a host has access to dozens of servers exposing hundreds of tools, those definitions alone can consume the majority of the context window before the model has even read the user's message.

![Comparison of loading all tools upfront versus discovering tools on demand. The upfront approach consumes \~150,000 tokens on definitions alone, while progressive discovery uses \~2,000 tokens by loading only what the task requires.](https://mintcdn.com/mcp/JXfd5cBmEUh_qPUI/images/progressive-discovery.svg?fit=max\&auto=format\&n=JXfd5cBmEUh_qPUI\&q=85\&s=db39f47006107f04af43b5eeae2d6022)

Progressive discovery avoids this:

* The host fetches tool definitions via `tools/list` as normal, but defers injecting them into the model's context.
* The host provides a lightweight `search_tools` meta-tool to the model.
* The host loads full definitions into context only as needed.

### When to Use Progressive Discovery

Progressive discovery is best used when tool definitions take large parts of the context window. For a small
set of tools with tool definitions taking up a small part of the context window, loading all tools is fine.
Once the tool definitions take up a significant part of the available context window, clients should switch to progressive discovery. We recommend that clients implement thresholds to determine when to switch:

* Implement a threshold as a percentage of the context window. For example, 1%-5%.
* Load tool definitions. Once the threshold is reached, switch to progressive discovery.

### Choosing a Discovery Strategy

Once the model invokes the `search_tools` tool, we need to choose a search strategy:

* **Keyword-based**: Keyword matching (BM25, regex). Simple and effective, particularly for descriptive tool names and descriptions.
* **Embedding-based**: Vector-similarity retrieval over tool descriptions. Handles synonyms and semantic matching better.
* **Subagent-based**: A secondary model, often a small and fast model such as Claude Haiku or Gemini Flash, selects tools for the task. This usually works very well but can be more costly than embedding-based or keyword-based solutions.
* **Hybrid**: Combine approaches. For example, by scoring across keyword and embedding rankings, or choosing
  different strategies depending on use-case or query.

Some model providers already offer built-in tool search. For example, [OpenAI](https://developers.openai.com/api/docs/guides/tools-tool-search) and [Anthropic](https://platform.claude.com/docs/en/agents-and-tools/tool-use/tool-search-tool) support this natively; check your provider's documentation for an equivalent. When available, you may prefer the platform's tool search over a custom implementation. Build your own when the provider doesn't offer one or when you need specialized retrieval logic (e.g., domain-specific ranking or access-control filtering).

The three-layer pattern below illustrates a custom search-based approach in detail, but the layered principle (catalog, inspect, execute) applies regardless of retrieval mechanism.

### Using Progressive Discovery

One common implementation for progressive discovery uses a search-based three-layer approach:

**Layer 1: Catalog.** The host exposes a small set of meta-tools for searching available capabilities. A `search_tools` tool accepts a natural-language query and returns matching tool names with brief descriptions.

```typescript theme={null}
// The model calls a lightweight search tool
search_tools({ query: "update salesforce record" })

// Returns concise matches: names and one-line descriptions only
→ [
    { name: "salesforce_updateRecord", description: "Update fields on a Salesforce object" },
    { name: "salesforce_upsertRecord", description: "Insert or update based on external ID" }
  ]
```

**Layer 2: Inspect.** Once the model identifies a candidate, it fetches the full definition (input schema, output schema, documentation) for that tool only.

```typescript theme={null}
// The model inspects only the tool it needs
get_tool_details({ name: "salesforce_updateRecord" });
```

This returns the complete schema for a single tool:

```json theme={null}
{
  "name": "salesforce_updateRecord",
  "description": "Updates a record in Salesforce",
  "inputSchema": {
    "type": "object",
    "properties": {
      "objectType": {
        "type": "string",
        "description": "Salesforce object type"
      },
      "recordId": { "type": "string", "description": "Record ID to update" },
      "data": { "type": "object", "description": "Fields to update" }
    },
    "required": ["objectType", "recordId", "data"]
  }
}
```

**Layer 3: Execute.** The model calls the tool with full knowledge of its interface, having loaded only the definitions it needed.

This pattern reduces token usage dramatically and can improve tool selection accuracy: the model focuses on a few relevant tools rather than scanning hundreds of irrelevant ones. Other discovery strategies (embeddings, subagents, etc.) follow the same layered principle but substitute different retrieval mechanisms in the catalog layer.

### Dynamic Server Management

Progressive discovery extends beyond individual tools to entire servers. Rather than connecting to every configured server at startup, a host can:

1. Maintain a registry of available servers and their high-level descriptions.
2. Connect to a server only when the model determines it needs that server's capabilities.
3. Disconnect servers that are no longer relevant to the current task, freeing context.

```mermaid theme={null}
sequenceDiagram
    participant Model
    participant Host
    participant Registry
    participant Server

    Model->>Host: search_available_servers("CRM")
    Host->>Registry: Query available servers
    Registry-->>Host: Salesforce server (not connected)
    Host-->>Model: Salesforce server available

    Model->>Host: enable_server("salesforce")
    Host->>Server: server/discover
    Server-->>Host: Supported versions + capabilities
    Host->>Server: tools/list
    Server-->>Host: Tool definitions
    Host-->>Model: Salesforce server connected

    Note over Model: Task complete

    Model->>Host: disable_server("salesforce")
    Host-->>Model: Server disconnected, context freed
```

This works especially well for general-purpose agents, where the user's intent isn't known upfront. The agent starts with a minimal set of always-on servers and connects others as needed. Combined with [agent skills](/docs/2026-07-28/develop/build-with-agent-skills), a skill file can declare which MCP servers it needs, and the host connects them only when that skill is invoked.

### Implementation Guidelines

When implementing progressive discovery:

| Guideline | Rationale |
| - | - |
| **Offer multiple detail levels** | Let the model choose between name-only, name-and-description, or full-schema responses. |
| **Cache tool definitions** | Once fetched from a server, memoize the definition host-side so re-injecting it later doesn't need another `tools/list` round trip. This is separate from what's currently in the model's context. |
| **Refresh on `list_changed`** | If the server declares `listChanged: true` for tools, open a [`subscriptions/listen`](/specification/2026-07-28/basic/patterns/subscriptions) stream with `toolsListChanged: true`, and re-index the search catalog when the server sends `notifications/tools/list_changed`. |
| **Group tools by server** | Present tools organized by their source server so the model can reason about related capabilities. |

### Caching

Each list result (such as `tools/list`), as well as each `server/discover` and
`resources/read` result, carries `ttlMs` and `cacheScope` hints. Follow them as defined in the
specification's [caching utility](/specification/2026-07-28/server/utilities/caching). In particular,
treat a cached list as stale once a `list_changed` notification arrives, even before its TTL
expires.

### Interaction with Prompt Caching

Most providers cache the prompt prefix, including the `tools` array. Adding or removing tool
definitions mid-conversation invalidates that cache, and the resulting miss can cost more tokens
than the definitions you removed. To preserve caching:

* Append newly discovered definitions after the cache breakpoint rather than re-sorting the
  `tools` array, or route every call through a single stable `call_tool({name, args})` meta-tool
  so the array never changes.
* Treat server disconnection as a conversation-boundary operation rather than a per-turn one.
* Consult your provider's caching documentation alongside the tool-search links above.

## Programmatic Tool Calling / Code Mode

With direct tool calling, every tool invocation is a round trip: the model generates a tool call, the client executes it, and the full result flows back into the model's context. When a task requires chaining multiple tools (read a document, transform it, write it somewhere else), each intermediate result passes through the model, consuming tokens and adding latency even when it has nothing to do with them.

Programmatic tool calling (sometimes called "code mode") provides a way for clients to **compose tool calls** effectively. Instead of calling tools directly, the model writes code that calls tools. The code executes in a sandboxed environment, and only the final result returns to the model.

Programmatic tool calling is powerful and allows for more efficient use of MCP tools and resources, but requires
clients to implement a sandbox environment.

![Comparison of direct tool calling versus programmatic tool calling. Direct calling passes every intermediate result through the model (\~100K+ tokens). Programmatic calling sends a \~200-token script to a sandbox, which executes the tool calls and returns a \~15-token summary.](https://mintcdn.com/mcp/JXfd5cBmEUh_qPUI/images/programmatic-tool-calling.svg?fit=max\&auto=format\&n=JXfd5cBmEUh_qPUI\&q=85\&s=a2be82d097bb7cd7c7fd415918b1571d)

### How It Works

The host converts MCP tool schemas into a typed API available inside a sandbox. When the model needs tools, it writes a script and executes it.

**Step 1: Generate a programmatic API from MCP schemas.** The host reads each server's tool definitions and produces typed functions based on each tool's arguments and `outputSchema`:

```typescript theme={null}
// Auto-generated from the Logging MCP server's tool schema
interface LogEntry {
  timestamp: string;
  message: string;
  level: string;
}

function logging_getLogs(input: {
  level: "error" | "warn" | "info";
  since: number;
}): Promise<{ entries: LogEntry[] }> {
  return mcp.callTool<{ entries: LogEntry[] }>("logging_getLogs", input);
}

// Auto-generated from the Ticketing MCP server's tool schema
function ticketing_createIssue(input: {
  title: string;
  body?: string;
  priority: "low" | "medium" | "high";
}): Promise<{ issueId: string }> {
  return mcp.callTool<{ issueId: string }>("ticketing_createIssue", input);
}
```

MCP Servers can provide an optional [`outputSchema`](/specification/2026-07-28/server/tools#output-schema) for each tool. When an output schema is present, the host can produce precise return types (like `LogEntry` above).

When an output schema is absent, prefer the simple path:

* **Use a generic type and move on.** Accept `any` or `string` and handle the unstructured output downstream. The real fix is for server authors to provide `outputSchema`.
* **Extract a typed result using a fast model**, for single-shot calls outside loops. Expose a host-brokered `extract(value, ExpectedType)` helper through the same stub-interception path as MCP tool calls so the sandbox itself never opens a network connection. The helper routes to a small model (for example, Claude Haiku or Gemini Flash) to coerce the value into `ExpectedType`. This adds per-call latency and can hallucinate or drop fields, so validate the result against `ExpectedType` before use.

**Step 2: The model writes code against these APIs.** Rather than making separate tool calls with full results flowing through context between them, the model writes a single script. Consider a task like "find all error logs from the past hour and file a ticket for each unique error." With direct tool calling, thousands of log entries would flow through the model's context. With code, the model filters in the sandbox:

```typescript theme={null}
// Model-generated code, executes in sandbox
const logs = await logging_getLogs({
  level: "error",
  since: Date.now() - 3600000,
});

// Filter and deduplicate inside the sandbox, not in the model's context
const uniqueErrors = new Map<string, LogEntry>();
for (const log of logs.entries) {
  if (!uniqueErrors.has(log.message)) {
    uniqueErrors.set(log.message, log);
  }
}

for (const [message, log] of uniqueErrors) {
  await ticketing_createIssue({
    title: `Error: ${message}`,
    body: `First seen: ${log.timestamp}\nOccurrences: ${
      logs.entries.filter((l) => l.message === message).length
    }`,
    priority: "high",
  });
}

console.log(
  `Filed ${uniqueErrors.size} tickets from ${logs.entries.length} error logs`,
);
```

**Step 3: The sandbox executes the code.** Function calls inside the sandbox are intercepted and routed back to the appropriate MCP server through the host broker. The log data and ticket creation flow directly between servers without ever entering the model's context. Only the `console.log` output, a single summary line, returns to the model.

### Choosing a Sandbox

The right sandbox depends on the language you want the model to write, your host application's language, and how much isolation you need. The table lists example runtimes rather than endorsements; evaluate maturity for your use case:

| Sandboxed language | Runtime / Library | Host language | Approach |
| - | - | - | - |
| **JavaScript** | [Deno](https://github.com/denoland/deno), `isolated-vm` | Rust / Node / CLI | V8-based runtimes with fine-grained permissions. Can disable all permissions for full lockdown. |
| **Python** | [Monty](https://github.com/pydantic/monty) *(experimental)* | Rust | Minimal Python interpreter built for AI use cases. No I/O by default. |
| **TypeScript** | [pctx](https://github.com/portofcontext/pctx) *(early-stage)* | Python / Rust | Incorporates code mode concepts as a library, with low-level Rust support. |
| **Any (via Wasm)** | [Wasmtime](https://github.com/bytecodealliance/wasmtime) | Rust / C / Go | Compile any language to Wasm and run it with capability-based security. |

Regardless of sandbox, the integration pattern is the same: the host injects function stubs, intercepts calls over an in-process or stdio channel (so network permissions can stay fully denied), and dispatches them as `tools/call` requests to MCP servers.

### Execution Architecture

The implementation has three components:

```mermaid theme={null}
flowchart LR
    subgraph Host["MCP Host"]
        A[LLM] -->|writes code| B[Sandbox]
        B -->|function call| C[MCP Client]
        C -->|return value| B
        B -->|console output| A
    end
    C -->|tool call| D[MCP Server A]
    C -->|tool call| E[MCP Server B]
    D -->|result| C
    E -->|result| C
```

**The sandbox** runs model-generated code in an isolated environment with no direct network access. Its only interface to the outside world is through the generated function stubs, which route calls back to the host.

**The host** acts as a broker. It receives function calls from the sandbox, maps them to the correct MCP server, executes the tool call, and returns the result to the sandbox. Authorization tokens and credentials are held by the host and never exposed to the generated code.

**The model** sees only what the sandbox returns, typically the output of `console.log` statements or a final return value. This gives the model (and the client developer) precise control over what enters the context window.

### Security Considerations

Programmatic tool calling introduces a code execution surface that requires careful sandboxing:

* **Per-call authorization**: The broker is still the MCP host for spec purposes. Apply the same human-in-the-loop confirmation policy to sandbox-originated calls that you apply to direct calls (see [Tools: Security](/specification/2026-07-28/server/tools#security-considerations)). Approving the script does not grant blanket approval for every tool call it makes at runtime; hosts may grant categorical approval (for example, "allow `ticketing_createIssue` for this script run") rather than prompting per iteration, but the broker must still evaluate each call against that grant.
* **Cross-server data flow**: Tool results from one server are untrusted input to another. The broker should apply the same input-review policy to brokered calls as to direct ones; output truncation alone does not prevent exfiltration.
* **Network isolation**: The sandbox should have no direct network access. All external communication flows through the host broker, which enforces authorization and access control.
* **No credential exposure**: API keys and tokens are held by the host. The generated code calls typed functions; the host adds authentication when forwarding to servers.
* **Resource limits**: Set timeouts and memory limits on sandbox execution to prevent runaway scripts.
* **Output filtering**: Validate and truncate sandbox console output before feeding it back to the model.

### Error Handling

MCP tool errors arrive as a successful response with
[`isError: true`](/specification/2026-07-28/server/tools#error-handling) rather than a transport
failure. Generated wrappers should convert this into a thrown exception so model-authored code
can use `try`/`catch`. If an uncaught error terminates the script, surface it as the script's
result so the model can self-correct; the model is responsible for reporting any partial side
effects already committed.

## Combining Both Patterns

Progressive discovery and programmatic tool calling work well together. The model uses discovery tools to identify which tools it needs, loads their schemas, and then writes a single script that calls multiple tools in one execution pass. This combination minimizes both the token cost of tool definitions *and* the token cost of tool results, keeping the model's context focused on reasoning rather than passing data through it.